---
title: Additional resources
url: https://platform.claude.com/docs/en/about-claude/additional-resources
description: Learning resources and documentation formats optimized for AI ingestion.
---

## Learning resources

<CardGroup cols={3}>
  <Card title="Quickstarts" icon="lightning" href="https://github.com/anthropics/claude-quickstarts">
    Deployable applications built with the API.
  </Card>

  <Card title="Courses" icon="graduation-cap" href="https://academy.claude.com/courses">
    Step-by-step lessons on building with Claude.
  </Card>

  <Card title="Claude Cookbook" icon="fork-knife" href="https://platform.claude.com/cookbook">
    Replicable code samples and implementations.
  </Card>

  <Card title="Use case guides" icon="compass" href="https://platform.claude.com/docs/en/about-claude/use-case-guides/overview">
    In-depth production guides for building common use cases with Claude.
  </Card>

  <Card title="Glossary" icon="book-bookmark" href="https://platform.claude.com/docs/en/about-claude/glossary">
    Key terms and concepts for working with Claude and language models.
  </Card>
</CardGroup>

## Resources for AI ingestion

<CardGroup cols={2}>
  <Card title="API primer for Claude ingestion" icon="settings" href="https://platform.claude.com/docs/en/claude_api_primer">
    Concise API guide meant for ingestion by Claude.
  </Card>

  <Card title="llms.txt" icon="file" href="https://platform.claude.com/llms.txt">
    LLM-optimized documentation index.
  </Card>
</CardGroup>