---
title: Glossary
url: https://platform.claude.com/docs/en/about-claude/glossary
description: These concepts are not unique to Claude. This page presents a brief summary of key terms.
---

## Context window

The “context window” refers to the amount of text a language model can look back on and reference when generating new text. This is different from the large corpus of data the language model was trained on, and instead represents a “working memory” for the model. A larger context window allows the model to process and respond to more complex and lengthy prompts, whereas a smaller context window might limit the model’s ability to handle longer prompts or maintain coherence over extended conversations.

See the [guide to understanding context windows](https://platform.claude.com/docs/en/build-with-claude/context-windows) to learn more.

## Fine-tuning

Fine-tuning is the process of further training a pretrained language model using additional data. This causes the model to start representing and mimicking the patterns and characteristics of the fine-tuning dataset. Claude is not a bare language model; it has already been fine-tuned to be a helpful assistant. The Claude API does not currently offer fine-tuning, but ask your Anthropic contact if you are interested in exploring this option. Fine-tuning can be useful for adapting a language model to a specific domain, task, or writing style, but it requires careful consideration of the fine-tuning data and the potential impact on the model’s performance and biases.

## HHH

HHH (helpful, honest, harmless) is a research framework that informs how Claude is trained to be beneficial to society. It is distinct from the Claude product tagline, “AI assistant for life and work.”

* A **helpful** AI will attempt to perform the task or answer the question posed to the best of its abilities, providing relevant and useful information.
* An **honest** AI will give accurate information, and not hallucinate or confabulate. It will acknowledge its limitations and uncertainties when appropriate.
* A **harmless** AI will not be offensive or discriminatory, and when asked to aid in a dangerous or unethical act, the AI should politely refuse and explain why it cannot comply.

## Latency

Latency, in the context of generative AI and large language models, refers to the time it takes for the model to respond to a given prompt. It is the delay between submitting a prompt and receiving the generated output. Lower latency indicates faster response times, which is crucial for real-time applications, chatbots, and interactive experiences. Factors that can affect latency include model size, hardware capabilities, network conditions, and the complexity of the prompt and the generated response.

## LLM

Large language models (LLMs) are AI language models with many parameters that are capable of performing a variety of surprisingly useful tasks. These models are trained on vast amounts of text data and can generate human-like text, answer questions, summarize information, and more. Claude, an AI assistant for life and work built by Anthropic, is based on a large language model that has been fine-tuned and trained using RLHF.

## MCP (Model Context Protocol)

Model Context Protocol (MCP) is an open protocol that standardizes how applications provide context to LLMs. Like a USB-C port for AI applications, MCP provides a unified way to connect AI models to different data sources and tools. MCP allows AI systems to maintain consistent context across interactions and access external resources in a standardized manner. See the [MCP documentation](https://modelcontextprotocol.io/) to learn more.

## MCP connector

The MCP connector is a feature that allows API users to connect to MCP servers directly from the Messages API without building an MCP client. This allows seamless integration with MCP-compatible tools and services through the Claude API. The MCP connector supports features such as tool calling and is available in beta. See the [MCP connector](https://platform.claude.com/docs/en/agents-and-tools/mcp-connector) documentation to learn more.

## Pretraining

Pretraining is the initial process of training language models on a large unlabeled corpus of text. In Claude’s case, autoregressive language models (such as Claude’s underlying model) are pretrained to predict the next word, given the previous context of text in the document. These pretrained models are not inherently good at answering questions or following instructions, and often require deep skill in prompt engineering to elicit the behaviors you want. Fine-tuning and RLHF are used to refine these pretrained models, making them more useful for a wide range of tasks.

## RAG (retrieval augmented generation)

Retrieval augmented generation (RAG) is a technique that combines information retrieval with language model generation to improve the accuracy and relevance of the generated text, and to better ground the model’s response in evidence. In RAG, a language model is augmented with an external knowledge base or a set of documents that is passed into the context window. The data is retrieved at runtime when a query is sent to the model, although the model itself does not necessarily retrieve the data (but can with [tool use](https://platform.claude.com/docs/en/agents-and-tools/tool-use/overview) and a retrieval function). When generating text, relevant information first must be retrieved from the knowledge base based on the input prompt, and then passed to the model along with the original query. The model uses this information to guide the output it generates. This allows the model to access and use information beyond its training data, reducing the reliance on memorization and improving the factual accuracy of the generated text. RAG can be particularly useful for tasks that require up-to-date information, domain-specific knowledge, or explicit citation of sources. However, the effectiveness of RAG depends on the quality and relevance of the external knowledge base and the knowledge that is retrieved at runtime.

## RLHF

Reinforcement learning from human feedback (RLHF) is a technique used to train a pretrained language model to behave in ways that are consistent with human preferences. This can include helping the model follow instructions more effectively or act more like a chatbot. Human feedback consists of ranking a set of two or more example texts, and the reinforcement learning process encourages the model to prefer outputs that are similar to the higher-ranked ones. Claude has been trained using RLHF to be a more helpful assistant. For more details, you can read Anthropic’s [paper on RLHF](https://arxiv.org/abs/2204.05862).

## Temperature

Temperature is a parameter that controls the randomness of a model’s predictions during text generation. Higher temperatures lead to more creative and diverse outputs, allowing for multiple variations in phrasing and, in the case of fiction, variation in answers as well. Lower temperatures result in more conservative and deterministic outputs that stick to the most probable phrasing and answers. Adjusting the temperature allows users to encourage a language model to explore rare, uncommon, or surprising word choices and sequences, rather than only selecting the most likely predictions.

Users might encounter non-determinism in APIs. Even with temperature set to 0, the results will not be fully deterministic, and identical inputs might produce different outputs across API calls. This applies both to Anthropic’s first-party inference service and to inference through third-party cloud providers.

## TTFT (time to first token)

Time to first token (TTFT) is a performance metric that measures the time it takes for a language model to generate the first token of its output after receiving a prompt. It is an important indicator of the model’s responsiveness and is particularly relevant for interactive applications, chatbots, and real-time systems where users expect quick initial feedback. A lower TTFT indicates that the model can start generating a response faster, providing a more seamless and engaging user experience. Factors that can influence TTFT include model size, hardware capabilities, network conditions, and the complexity of the prompt.

## Tokens

Tokens are the smallest individual units of a language model, and can correspond to words, subwords, characters, or even bytes (in the case of Unicode). For Claude, the number of characters a token represents depends on the model and the language. Claude 4.7 and later models and Claude Mythos Preview use a newer tokenizer that produces approximately 30 percent more tokens for the same text than earlier models, on which a token represents approximately 3.5 English characters. To get exact counts, use [token counting](https://platform.claude.com/docs/en/build-with-claude/token-counting) with the model you plan to use. Tokens are typically hidden when interacting with language models at the “text” level but become relevant when examining the exact inputs and outputs of a language model. When Claude is provided with text to evaluate, the text (consisting of a series of characters) is encoded into a series of tokens for the model to process. Larger tokens improve data efficiency during inference and pretraining (and are used when possible), whereas smaller tokens allow a model to handle uncommon or never-before-seen words. The choice of tokenization method can impact the model’s performance, vocabulary size, and ability to handle out-of-vocabulary words.
