---
title: API credits for Max, Ultra, and Team plans
url: https://platform.claude.com/docs/en/about-claude/api-credits-for-subscribers
description: Claim the monthly Claude Platform credits included with Claude Max, Ultra, and Team plans, and learn what they cover.
---

Claude Max, Ultra, and Team plans include monthly credits for the Claude API. To claim them, you link a [Claude Console](https://platform.claude.com/) organization to your plan. Credits then arrive in that organization each billing cycle (or monthly for annual plans), and you can use them to build and run your own applications and agents. You don’t need to add a payment method to Claude Platform.

<Note>
  These credits apply only to the Claude API. They aren’t available on any [cloud platform](https://platform.claude.com/docs/en/api/overview#cloud-platform-apis), even if you use the Claude Console with that platform.
</Note>

## Summary

| Topic | Details |
| ----- | ----- |
| **Eligible plans** | Max, Ultra, and Team, including discounted Team plans |
| **Monthly amount** | $100 USD (Max), $200 USD (Ultra), up to $500 USD (Team, pooled\*) |
| **Covers** | Claude API, Claude Managed Agents, the Claude Agent SDK, and playground |
| **Doesn’t cover** | Claude Code, extra usage in the Claude apps |
| **Refresh** | Each billing cycle (or monthly for annual plans) |
| **Expiry** | End of each billing cycle (or monthly for annual plans), with no rollover |
| **Payment method for Claude Platform** | Not required |

## API credit amounts

| Plan | Monthly credit |
| ----- | ----- |
| Max | $100 USD |
| Ultra | $200 USD |
| Team, Standard seat | $20 USD per seat\* |
| Team, Premium seat | $100 USD per seat\* |
| Discounted Team plans (Nonprofit, Scientists) | Same as Team: $20 USD per Standard seat, $100 USD per Premium seat\* |

\*On Team plans, credits for all seats are pooled into one monthly balance, capped at $500 USD. Each monthly credit, including the first, is based on the seats on your plan at the start of that billing month. For example, a team with three Standard seats and two Premium seats receives $260 USD a month. Adding another Premium seat raises the next month’s credit to $360 USD.

## Eligibility

* Your eligible plan must be active and in good standing.
* New subscribers can claim credits after 7 days on an eligible plan.
* Plans purchased through Claude for iOS or Claude for Android are eligible. Claim your credits on [claude.ai](https://claude.ai) in a web browser.
* Free, Pro, and Enterprise plans aren’t eligible.

## Claim your credits

### Before you start

You need both of the following roles:

| Where | Required role |
| ----- | ----- |
| **Claude plan** | Max or Ultra: the subscriber<br />Team: Primary Owner, Owner |
| **Claude Console organization** | Admin or Billing |

If you don’t have a Claude Console organization, create one in the Console at [platform.claude.com](https://platform.claude.com/) first, or create one during the claim flow.

### Steps

<Steps>
  <Step title="Open billing settings">
    On claude.ai, go to **Settings > Billing** on a Max or Ultra plan, or **Organization settings > Billing** on a Team plan.
  </Step>

  <Step title="Link a Console organization">
    In the **API credits** section, select the Console organization that should receive the credits, then accept the [program terms](https://www.anthropic.com/legal/credit-terms) by linking.
  </Step>

  <Step title="Start building">
    Your credits appear in the **Promotional credits** section of the [Billing](https://platform.claude.com/spending/billing) page (`platform.claude.com/spending/billing`) in the Console. Make your first request in the linked organization. See [Get started with Claude](https://platform.claude.com/docs/en/get-started).
  </Step>
</Steps>

<Warning>
  Each plan links to one Console organization, and each Console organization can receive credits from one plan. You can’t change the linked organization yourself, so link the organization you plan to build in. To change it later, [contact support](https://support.claude.com/en/articles/9015913-how-to-get-support).
</Warning>

Subscribers who aren’t eligible don’t see API credits in their settings page. If you think you should be eligible but don’t see the API credits, [contact support](https://support.claude.com/en/articles/9015913-how-to-get-support).

## What the credits cover

These API credits can only be used on the Claude Platform. The following table shows which products are covered:

| Product | Covered |
| ----- | ----- |
| [Claude API](https://platform.claude.com/docs/en/api/overview) | Yes |
| [Claude Managed Agents](https://platform.claude.com/docs/en/managed-agents/overview) | Yes |
| [Claude Agent SDK](https://code.claude.com/docs/en/agent-sdk/overview) | Yes |
| [Playground](https://platform.claude.com/playground) in the Claude Console | Yes |
| Claude Code | No |
| Extra usage in the Claude apps | No |
| Any [cloud platform](https://platform.claude.com/docs/en/api/overview#cloud-platform-apis) | No |

## How credits are applied

* **Timing.** Credits arrive each billing cycle, shortly after your plan payment is processed. On annual plans, credits arrive monthly.
* **Order.** Included credits are spent first, then any credits you’ve purchased. Auto-reload is based only on your purchased balance. It reloads when that balance reaches your threshold, even if included credits remain.
* **Expiry.** Unused credits expire at the end of each billing cycle (or monthly for annual plans) and don’t roll over.
* **Sharing.** All usage of the [covered products](https://platform.claude.com/docs/en/about-claude/api-credits-for-subscribers#what-the-credits-cover) in the linked organization draws from the same balance. To cap spending on a project, give it its own workspace and set that workspace’s [spend limit](https://platform.claude.com/docs/en/manage-claude/workspaces#setting-workspace-limits).
* **Visibility.** Your credits appear in the **Promotional credits** section of the [Billing](https://platform.claude.com/spending/billing) page (`platform.claude.com/spending/billing`) in the Console, with the amount and expiry date.
* **Your Claude plan.** Credits don’t change your usage limits in Claude or Claude Code.

## Spend limits and rate limits

Credits don’t change how [rate limits and spend limits](https://platform.claude.com/docs/en/api/rate-limits) work:

* Usage paid with credits counts toward your organization’s [monthly spend cap](https://platform.claude.com/docs/en/api/rate-limits#spend-limits). Spend caps reset on the first of each calendar month, whereas credits refresh on your billing cycle (or monthly for annual plans).
* Organizations linked to an eligible plan move up to at least the Start tier. If their monthly credits are over $200 USD, they move up to at least the Build tier.
* Claiming credits doesn’t otherwise change your [usage tier](https://platform.claude.com/docs/en/api/rate-limits#about-rate-limits), and these credits don’t count toward moving to a higher tier.

### When credits run out

* **If the organization has other credits**, requests continue using purchased credits. Auto-reload, if it’s turned on, adds credits to the purchased balance.
* **If the organization has no credits left**, API requests stop until your next monthly API credits arrive. Usage is never charged to your Claude plan. To keep building, purchase credits or turn on auto-reload on the [Billing](https://platform.claude.com/spending/billing) page (`platform.claude.com/spending/billing`) in the Console.
* **If your organization is invoiced through Anthropic sales**, usage beyond the API credits is billed as usual.

When the balance is exhausted, requests return:

```text wrap
Your credit balance is too low to access the Anthropic API. Please go to Plans & Billing to upgrade or purchase credits.
```

If an organization holds only these credits and sends a request they don’t cover, such as a Claude Code session, Claude Code displays:

```text wrap
Credit balance too low · Add funds: https://platform.claude.com/spending/billing
```

## If your plan changes

| Change | What happens |
| ----- | ----- |
| Cancel, downgrade to an ineligible plan, or refund | New credits stop when your plan ends. Credits you already have stay usable until they expire. |
| Upgrade from Max to Ultra | You receive prorated API credits right away, then $200 USD each billing cycle. If you subscribe through Google Play, the $200 USD credit arrives later, by your next renewal at the latest. |
| Upgrade from Max or Ultra to Team | The link to your Max or Ultra plan ends. A Team owner can claim the team’s credits after the Team plan has been active for 7 days. |
| Add or remove Team seats | Seats added to your plan count from the next billing month’s credit. Seats you remove stay on your plan until it renews, so the credit might be lower after that. The pool stays capped at $500 USD. |

## Use your credits efficiently

Your monthly cost depends mainly on the model you choose and how often your application runs. To use fewer credits:

* Choose a model that fits each task. To learn how, see [Choosing the right model](https://platform.claude.com/docs/en/about-claude/models/choosing-a-model).
* Use [prompt caching](https://platform.claude.com/docs/en/build-with-claude/prompt-caching) for repeated context.
* Use the [Message Batches API](https://platform.claude.com/docs/en/build-with-claude/batch-processing) for work that doesn’t need an immediate response. It costs 50 percent less.
* Check [pricing](https://platform.claude.com/docs/en/about-claude/pricing) and track spend on the [Cost](https://platform.claude.com/spending/cost) page in the Claude Console.

## Related

* [Rate limits and spend limits](https://platform.claude.com/docs/en/api/rate-limits)
* [Workspaces](https://platform.claude.com/docs/en/manage-claude/workspaces)
* [Pricing](https://platform.claude.com/docs/en/about-claude/pricing)
* [Help Center: API credits for Max, Ultra, and Team plans](https://support.claude.com/en/articles/17154008)