---
title: Model deprecations
url: https://platform.claude.com/docs/en/about-claude/model-deprecations
description: See which Claude models are active, deprecated, or retired, and find retirement dates and recommended replacements for models and API parameters.
---

As safer and more capable models launch, Anthropic regularly retires older ones. Applications relying on Claude models might need occasional updates to keep working.

This page lists all API deprecations, along with recommended replacements.

## Overview

Anthropic uses the following terms to describe the model lifecycle:

* **Active:** The model is fully supported and recommended for use.
* **Legacy:** The model will no longer receive updates and might be deprecated in the future.
* **Deprecated:** The model is still functional but no longer recommended. Anthropic provides a recommended replacement and assigns a retirement date.
* **Retired:** The model is no longer available for use. Requests to retired models fail.

<Warning>
  Deprecated models are likely to be less reliable than active models. Move workloads to active models to maintain the highest level of support and reliability.
</Warning>

The dates on this page apply to Anthropic-operated platforms: the Claude API, [Claude Platform on AWS](https://platform.claude.com/docs/en/build-with-claude/claude-platform-on-aws), [Claude Models on Google Cloud (Anthropic managed)](https://platform.claude.com/docs/en/build-with-claude/claude-models-on-google-cloud/anthropic-managed), and [Microsoft Foundry](https://platform.claude.com/docs/en/build-with-claude/claude-in-microsoft-foundry). Where one of these platforms has a different date for a model, this page gives that date with the platform’s name.

Claude Models on Google Cloud (Google managed) and Amazon Bedrock are partner-operated platforms. They set their own retirement schedules, so a model’s lifecycle status and dates can differ there. See the [Amazon Bedrock (`bedrock-mantle`)](https://platform.claude.com/docs/en/build-with-claude/claude-in-amazon-bedrock#supported-models), [Amazon Bedrock (`bedrock-runtime`)](https://platform.claude.com/docs/en/build-with-claude/claude-on-amazon-bedrock-legacy#api-model-ids), and [Claude Models on Google Cloud (Google managed)](https://platform.claude.com/docs/en/build-with-claude/claude-models-on-google-cloud/google-managed#api-model-ids) model tables.

## Migrating to replacements

Once a model is deprecated, migrate all usage to its [recommended replacement](https://platform.claude.com/docs/en/about-claude/model-deprecations#deprecation-history) or another active model before the retirement date. Once the model is retired, requests to it fail. On the Claude API, the Messages API returns a [404 `not_found_error`](https://platform.claude.com/docs/en/api/errors#http-errors).

To help measure the performance of replacement models on your tasks, consider thorough testing of your applications with the new models well before the retirement date.

For specific instructions on migrating to the latest Claude models, see [Migration guides](https://platform.claude.com/docs/en/about-claude/models/migration-guide).

## Notifications

Before a model retires, Anthropic announces the retirement on this page. Anthropic also emails customers with active deployments of that model on the Claude API. If you use a cloud platform, even one that Anthropic operates, check [which retirement dates apply to you](https://platform.claude.com/docs/en/about-claude/model-deprecations#overview) instead of relying on an email. For publicly released models, Anthropic gives at least 60 days’ notice before retirement.

## Auditing model usage

To help identify usage of deprecated models, you can access an audit of your API usage. Follow these steps:

1. Go to the [Usage](https://platform.claude.com/spending/api-usage) page in Claude Console.
2. Click **Export**.
3. Review the downloaded CSV to see usage broken down by API key and model.

This audit helps you locate any instances where your application is still using deprecated models, allowing you to prioritize updates to newer models before the retirement date.

## Best practices

1. Regularly check the documentation for updates on model deprecations.
2. Test your applications with newer models well before the retirement date of your current model.
3. Update your code to use the recommended replacement model as soon as possible.
4. Contact the support team if you need help with migration or have any questions.

## Deprecation downsides and mitigations

Anthropic currently deprecates and retires models to ensure capacity for new model releases. This comes with downsides:

* Users who value specific models must migrate to new versions.
* Researchers lose access to models for ongoing and comparative studies.
* Model retirement introduces safety- and model welfare-related risks.

At some point, Anthropic hopes to make past models publicly available again. In the meantime, Anthropic has committed to long-term preservation of model weights and other measures to help mitigate these impacts. For more details, see [Commitments on Model Deprecation and Preservation](https://www.anthropic.com/research/deprecation-commitments).

## Model status

Current and recently retired models are listed in the following table with their status:

| API model name | Current state | Deprecated | Tentative retirement date |
| :---- | :---- | :---- | :---- |
| claude-fable-5-2 | Active | N/A | Not sooner than November 9, 2027 |
| claude-mythos-5-2 | Active | N/A | Not sooner than November 9, 2027 |
| claude-fable-5-1 | Active | N/A | Not sooner than September 1, 2027 |
| claude-mythos-5-1 | Active | N/A | Not sooner than September 1, 2027 |
| claude-fable-5 | Active | N/A | Not sooner than June 9, 2027 |
| claude-mythos-5 | Active | N/A | Not sooner than June 9, 2027 |
| claude-mythos-preview | Deprecated | June 9, 2026 | To be announced |
| claude-opus-5-6 | Active | N/A | Not sooner than December 21, 2027 |
| claude-opus-5-5 | Active | N/A | Not sooner than September 22, 2027 |
| claude-opus-5 | Active | N/A | Not sooner than July 24, 2027 |
| claude-opus-4-8 | Active | N/A | Not sooner than May 28, 2027 |
| claude-opus-4-7 | Active | N/A | Not sooner than April 16, 2027 |
| claude-opus-4-6 | Active | N/A | Not sooner than February 5, 2027 |
| claude-opus-4-5-20251101 | Deprecated | November 23, 2026 | January 22, 2027 |
| claude-opus-4-1-20250805 | Retired | June 5, 2026 | August 5, 2026 |
| claude-opus-4-20250514 | Retired | April 14, 2026 | June 15, 2026 |
| claude-sonnet-5-6 | Active | N/A | Not sooner than December 21, 2027 |
| claude-sonnet-5-5 | Active | N/A | Not sooner than September 28, 2027 |
| claude-sonnet-5 | Active | N/A | Not sooner than June 30, 2027 |
| claude-sonnet-4-6 | Active | N/A | Not sooner than February 17, 2027 |
| claude-sonnet-4-5-20250929 | Retired | September 30, 2026 | November 30, 2026 |
| claude-sonnet-4-20250514 | Retired | April 14, 2026 | June 15, 2026 |
| claude-3-7-sonnet-20250219 | Retired | October 28, 2025 | February 19, 2026 |
| claude-haiku-5-5 | Active | N/A | Not sooner than October 7, 2027 |
| claude-haiku-4-5-20251001 | Active | N/A | Not sooner than October 15, 2026 |
| claude-3-5-haiku-20241022 | Retired | December 19, 2025 | February 19, 2026 |
| claude-3-haiku-20240307 | Retired | February 19, 2026 | April 20, 2026 |

## Deprecation history

All deprecations are listed in the following sections, with the most recent announcements first.

### 2026-11-23: Claude Opus 4.5 model

On November 23, 2026, Anthropic notified developers using Claude Opus 4.5 of its upcoming retirement on the Claude API.

| Retirement date | Deprecated model | Recommended replacement |
| ----- | ----- | ----- |
| January 22, 2027 | `claude-opus-4-5-20251101` | `claude-opus-5-6` or `claude-opus-5-5` |

The same date applies on Claude Models on Google Cloud (Anthropic managed) and Claude Platform on AWS. On Microsoft Foundry, Claude Opus 4.5 retires on February 22, 2027, for Azure subscriptions that sent requests to it before January 22, 2027. For other subscriptions, the date in the preceding table applies. [Partner-operated platforms](https://platform.claude.com/docs/en/about-claude/model-deprecations#overview) set their own dates.

This retirement includes `claude-opus-4-5`, the same model’s ID without a date.

Move to Claude Opus 5.6. If your organization can’t meet that model’s [data retention requirement](https://platform.claude.com/docs/en/models/opus-5-6/migration-guide?from-model=opus-4-5#data-retention), move to [Claude Opus 5.5](https://platform.claude.com/docs/en/models/opus-5-5/overview) instead. The [Claude Opus 5.6 migration guide](https://platform.claude.com/docs/en/models/opus-5-6/migration-guide#migrating-from-claude-opus-45) lists what to change. Most of those changes also apply to Claude Opus 5.5. For how the two differ, see [What’s new in Claude Opus 5.6](https://platform.claude.com/docs/en/models/opus-5-6/whats-new-opus-5-6).

### 2026-09-30: Claude Sonnet 4.5 model

<Note>
  This model was retired on [Anthropic-operated platforms](https://platform.claude.com/docs/en/about-claude/model-deprecations#overview) on November 30, 2026. It is available as a deprecated model on [Amazon Bedrock (`bedrock-runtime`)](https://platform.claude.com/docs/en/build-with-claude/claude-on-amazon-bedrock-legacy#api-model-ids).
</Note>

On September 30, 2026, Anthropic notified developers using Claude Sonnet 4.5 of its upcoming retirement on the Claude API.

| Retirement date | Deprecated model | Recommended replacement |
| ----- | ----- | ----- |
| November 30, 2026 | `claude-sonnet-4-5-20250929` | `claude-sonnet-5-6` |

This retirement includes `claude-sonnet-4-5`, the same model’s ID without a date.

To migrate, see the [Claude Sonnet 5.6 migration guide](https://platform.claude.com/docs/en/models/sonnet-5-6/migration-guide#migrating-from-sonnet-45).

If you use a platform other than the Claude API, see [which retirement dates apply](https://platform.claude.com/docs/en/about-claude/model-deprecations#overview).

### 2026-06-05: Claude Opus 4.1 model

<Note>
  This model was retired August 5, 2026.
</Note>

On June 5, 2026, Anthropic notified developers using Claude Opus 4.1 of its upcoming retirement on the Claude API.

| Retirement date | Deprecated model | Recommended replacement |
| ----- | ----- | ----- |
| August 5, 2026 | `claude-opus-4-1-20250805` | `claude-opus-4-8` |

### 2026-04-14: Claude Sonnet 4 and Claude Opus 4 models

<Note>
  These models were retired June 15, 2026.
</Note>

On April 14, 2026, Anthropic notified developers using Claude Sonnet 4 and Claude Opus 4 models of their upcoming retirement on the Claude API.

| Retirement date | Deprecated model | Recommended replacement |
| ----- | ----- | ----- |
| June 15, 2026 | `claude-sonnet-4-20250514` | `claude-sonnet-5-5` |
| June 15, 2026 | `claude-opus-4-20250514` | `claude-opus-4-8` |

### 2026-02-19: Claude Haiku 3 model

<Note>
  This model was retired April 20, 2026.
</Note>

On February 19, 2026, Anthropic notified developers using Claude Haiku 3 of its upcoming retirement on the Claude API.

| Retirement date | Deprecated model | Recommended replacement |
| ----- | ----- | ----- |
| April 20, 2026 | `claude-3-haiku-20240307` | `claude-haiku-4-5-20251001` |

### 2025-12-19: Claude Haiku 3.5 model

<Note>
  This model was retired February 19, 2026.
</Note>

On December 19, 2025, Anthropic notified developers using Claude Haiku 3.5 of its upcoming retirement on the Claude API.

| Retirement date | Deprecated model | Recommended replacement |
| ----- | ----- | ----- |
| February 19, 2026 | `claude-3-5-haiku-20241022` | `claude-haiku-4-5-20251001` |

### 2025-10-28: Claude Sonnet 3.7 model

<Note>
  This model was retired February 19, 2026.
</Note>

On October 28, 2025, Anthropic notified developers using Claude Sonnet 3.7 of its upcoming retirement on the Claude API.

| Retirement date | Deprecated model | Recommended replacement |
| ----- | ----- | ----- |
| February 19, 2026 | `claude-3-7-sonnet-20250219` | `claude-sonnet-5-5` |

### 2025-08-13: Claude Sonnet 3.5 models

<Note>
  These models were retired October 28, 2025.
</Note>

On August 13, 2025, Anthropic notified developers using Claude Sonnet 3.5 models of their upcoming retirement.

| Retirement date | Deprecated model | Recommended replacement |
| ----- | ----- | ----- |
| October 28, 2025 | `claude-3-5-sonnet-20240620` | `claude-sonnet-5-5` |
| October 28, 2025 | `claude-3-5-sonnet-20241022` | `claude-sonnet-5-5` |

### 2025-06-30: Claude Opus 3 model

<Note>
  This model was retired January 5, 2026.
</Note>

On June 30, 2025, Anthropic notified developers using Claude Opus 3 of its upcoming retirement.

| Retirement date | Deprecated model | Recommended replacement |
| ----- | ----- | ----- |
| January 5, 2026 | `claude-3-opus-20240229` | `claude-opus-4-8` |

### 2025-01-21: Claude 2, Claude 2.1, and Claude Sonnet 3 models

<Note>
  These models were retired July 21, 2025.
</Note>

On January 21, 2025, Anthropic notified developers using Claude 2, Claude 2.1, and Claude Sonnet 3 models of their upcoming retirements.

| Retirement date | Deprecated model | Recommended replacement |
| ----- | ----- | ----- |
| July 21, 2025 | `claude-2.0` | `claude-opus-4-8` |
| July 21, 2025 | `claude-2.1` | `claude-opus-4-8` |
| July 21, 2025 | `claude-3-sonnet-20240229` | `claude-sonnet-5-5` |

### 2024-09-04: Claude 1 and Instant models

<Note>
  These models were retired November 6, 2024.
</Note>

On September 4, 2024, Anthropic notified developers using Claude 1 and Instant models of their upcoming retirements.

| Retirement date | Deprecated model | Recommended replacement |
| ----- | ----- | ----- |
| November 6, 2024 | `claude-1.0` | `claude-haiku-4-5-20251001` |
| November 6, 2024 | `claude-1.1` | `claude-haiku-4-5-20251001` |
| November 6, 2024 | `claude-1.2` | `claude-haiku-4-5-20251001` |
| November 6, 2024 | `claude-1.3` | `claude-haiku-4-5-20251001` |
| November 6, 2024 | `claude-instant-1.0` | `claude-haiku-4-5-20251001` |
| November 6, 2024 | `claude-instant-1.1` | `claude-haiku-4-5-20251001` |
| November 6, 2024 | `claude-instant-1.2` | `claude-haiku-4-5-20251001` |

## API parameter deprecations

Anthropic occasionally deprecates request parameters that no longer apply to current models. A new model can reject a deprecated parameter, and a new [API version](https://platform.claude.com/docs/en/api/versioning) can remove it for every model.

| Parameter | Status | Behavior | Recommended replacement |
| ----- | ----- | ----- | ----- |
| `temperature`, `top_p`, `top_k` | Removed in [API version `2026-10-21`](https://platform.claude.com/docs/en/api/migration-2026-10-21#sampling-parameters) | Returns a 400 error. Earlier API versions return it when set to a non-default value on Claude 4.7 and later models and [Claude Mythos Preview](https://anthropic.com/glasswing). | Omit and use [prompting](https://platform.claude.com/docs/en/build-with-claude/prompt-engineering/claude-prompting-best-practices) to guide model behavior. |

For migration steps, see [Migration guides](https://platform.claude.com/docs/en/about-claude/models/migration-guide).