---
title: Pricing
url: https://platform.claude.com/docs/en/about-claude/pricing
description: Learn about Anthropic's pricing structure for models and features
---

This page provides detailed pricing information for Anthropic’s models and features. All prices are in USD.

For the most current pricing information, see the [Claude pricing](https://claude.com/pricing) page.

## Model pricing

The following table shows pricing for all Claude models:

| Model | Base input tokens | 5m cache writes | 1h cache writes | Cache hits and refreshes | Output tokens |
| :---- | :---- | :---- | :---- | :---- | :---- |
| Claude Fable 5.2 | $8 / MTok | $10 / MTok | $16 / MTok | $0.20 / MTok<sup>1</sup> | $40 / MTok |
| Claude Mythos 5.2 ([limited availability](https://support.claude.com/articles/14604842)) | $8 / MTok | $10 / MTok | $16 / MTok | $0.20 / MTok<sup>1</sup> | $40 / MTok |
| Claude Fable 5.1 | $10 / MTok | $12.50 / MTok | $20 / MTok | $0.25 / MTok<sup>1</sup> | $50 / MTok |
| Claude Mythos 5.1 ([limited availability](https://support.claude.com/articles/14604842)) | $10 / MTok | $12.50 / MTok | $20 / MTok | $0.25 / MTok<sup>1</sup> | $50 / MTok |
| Claude Fable 5 | $10 / MTok | $12.50 / MTok | $20 / MTok | $1 / MTok | $50 / MTok |
| Claude Mythos 5 ([limited availability](https://support.claude.com/articles/14604842)) | $10 / MTok | $12.50 / MTok | $20 / MTok | $1 / MTok | $50 / MTok |
| Claude Opus 5.6 | $4 / MTok | $5 / MTok | $8 / MTok | $0.20 / MTok<sup>2</sup> | $20 / MTok |
| Claude Opus 5.5 | $4 / MTok | $5 / MTok | $8 / MTok | $0.20 / MTok<sup>2</sup> | $20 / MTok |
| Claude Opus 5 | $5 / MTok | $6.25 / MTok | $10 / MTok | $0.50 / MTok | $25 / MTok |
| Claude Opus 4.8 | $5 / MTok | $6.25 / MTok | $10 / MTok | $0.50 / MTok | $25 / MTok |
| Claude Opus 4.7 | $5 / MTok | $6.25 / MTok | $10 / MTok | $0.50 / MTok | $25 / MTok |
| Claude Opus 4.6 | $5 / MTok | $6.25 / MTok | $10 / MTok | $0.50 / MTok | $25 / MTok |
| Claude Opus 4.5 | $5 / MTok | $6.25 / MTok | $10 / MTok | $0.50 / MTok | $25 / MTok |
| Claude Opus 4.1 ([retired, except on Claude Models on Google Cloud (Google managed) and Bedrock](https://platform.claude.com/docs/en/about-claude/model-deprecations)) | $15 / MTok | $18.75 / MTok | $30 / MTok | $1.50 / MTok | $75 / MTok |
| Claude Opus 4 ([retired, except on Claude Models on Google Cloud (Google managed)](https://platform.claude.com/docs/en/about-claude/model-deprecations)) | $15 / MTok | $18.75 / MTok | $30 / MTok | $1.50 / MTok | $75 / MTok |
| Claude Sonnet 5.6 | $2 / MTok | $2.50 / MTok | $4 / MTok | $0.10 / MTok<sup>2</sup> | $10 / MTok |
| Claude Sonnet 5.5 | $2 / MTok | $2.50 / MTok | $4 / MTok | $0.10 / MTok<sup>2</sup> | $10 / MTok |
| Claude Sonnet 5 | $2 / MTok<sup>3</sup> | $2.50 / MTok | $4 / MTok | $0.20 / MTok | $10 / MTok<sup>3</sup> |
| Claude Sonnet 4.6 | $3 / MTok | $3.75 / MTok | $6 / MTok | $0.30 / MTok | $15 / MTok |
| Claude Sonnet 4.5 ([retired, except on Amazon Bedrock (bedrock-runtime)](https://platform.claude.com/docs/en/about-claude/model-deprecations)) | $3 / MTok | $3.75 / MTok | $6 / MTok | $0.30 / MTok | $15 / MTok |
| Claude Sonnet 4 ([retired, except on Claude Models on Google Cloud (Google managed)](https://platform.claude.com/docs/en/about-claude/model-deprecations)) | $3 / MTok | $3.75 / MTok | $6 / MTok | $0.30 / MTok | $15 / MTok |
| Claude Haiku 5.5 (for prompts up to 100,000 tokens) | $0.10 / MTok | $0.125 / MTok | $0.20 / MTok | $0.01 / MTok | $0.50 / MTok |
| Claude Haiku 5.5 (for prompts over 100,000 tokens) | $0.50 / MTok | $0.625 / MTok | $1 / MTok | $0.05 / MTok | $2.50 / MTok |
| Claude Haiku 4.5 | $1 / MTok | $1.25 / MTok | $2 / MTok | $0.10 / MTok | $5 / MTok |

*<sup>1 Cache hits and refreshes on Claude Fable 5.2, Claude Mythos 5.2, Claude Fable 5.1, and Claude Mythos 5.1 are priced at 0.025x the base input price.</sup>*

*<sup>2 Cache hits and refreshes on Claude Opus 5.6, Claude Opus 5.5, Claude Sonnet 5.6, and Claude Sonnet 5.5 are priced at 0.05x the base input price.</sup>*

*<sup>All other models use the standard 0.1x multiplier.</sup>*

*<sup>3 The $2/$10 per million input/output token pricing for Claude Sonnet 5, announced at launch as introductory pricing through August 31, 2026, is now the standard price. The previously scheduled increase to $3/$15 per million input/output tokens on September 1, 2026 will not occur.</sup>*

* **MTok:** Million tokens. $5 / MTok is $5 for every million tokens.
* **5m cache writes:** Writing a prompt prefix to the 5-minute prompt cache.
* **1h cache writes:** Writing a prompt prefix to the 1-hour prompt cache.
* **Cache hits and refreshes:** Reading a prompt prefix from the prompt cache, which also refreshes it.
* **Limited access:** Available only to organizations verified through Anthropic’s verification programs, such as the [Cyber Verification Program](https://support.claude.com/articles/14604842). To request access, apply to the program that covers your use case.
* **Retired:** May still be available on other cloud platforms. See [Model deprecations](https://platform.claude.com/docs/en/about-claude/model-deprecations) for more.

Claude 4.7 and later models and Claude Mythos Preview use a newer tokenizer that contributes to their improved performance on a wide range of tasks. This tokenizer produces approximately 30% more tokens for the same text. The exact increase depends on the content and workload shape. Claude Sonnet 4.6 and earlier models use the previous tokenizer.

## Cloud platform pricing

This section covers partner-operated cloud platforms, where the cloud provider invoices you. For Anthropic-operated cloud platforms billed through a marketplace, see [Claude Platform on AWS pricing](https://platform.claude.com/docs/en/about-claude/pricing#claude-platform-on-aws-pricing), [Claude Models on Google Cloud (Anthropic managed) billing](https://platform.claude.com/docs/en/build-with-claude/claude-models-on-google-cloud/anthropic-managed#billing), and [Claude in Microsoft Foundry pricing](https://platform.claude.com/docs/en/about-claude/pricing#claude-in-microsoft-foundry-pricing).

For official pricing on [Claude Models on Google Cloud (Google managed)](https://platform.claude.com/docs/en/build-with-claude/claude-models-on-google-cloud/google-managed) and [Amazon Bedrock](https://platform.claude.com/docs/en/build-with-claude/claude-in-amazon-bedrock), visit:

* [Claude Models on Google Cloud (Google managed) pricing](https://cloud.google.com/vertex-ai/generative-ai/pricing#claude-models)
* [Amazon Bedrock pricing](https://aws.amazon.com/bedrock/pricing/)

<Note>
  **Regional and multi-region endpoint pricing for Claude 4.5 models and beyond**

  Starting with Claude Sonnet 4.5, Haiku 4.5, and Opus 4.5:

  * **Bedrock** offers two endpoint types: global endpoints (dynamic routing for maximum availability) and regional endpoints (guaranteed data routing through specific geographic regions).
  * **Claude Models on Google Cloud (Google managed)** offers global endpoints and multi-region endpoints (dynamic routing within a geographic area) for these models, and regional endpoints for Claude Sonnet 4.6 and earlier models.

  Regional and multi-region endpoints include a 10 percent premium over global endpoints. The Claude API (first-party) is global by default; for first-party data residency options and pricing, see [Data residency pricing](https://platform.claude.com/docs/en/about-claude/pricing#data-residency-pricing).

  For implementation details and code examples:

  * Amazon Bedrock global versus regional endpoints: [Claude in Amazon Bedrock (`bedrock-mantle`)](https://platform.claude.com/docs/en/build-with-claude/claude-in-amazon-bedrock#regions) or [Claude on Amazon Bedrock (`bedrock-runtime`)](https://platform.claude.com/docs/en/build-with-claude/claude-on-amazon-bedrock-legacy#global-vs-regional-endpoints), depending on whether you call `bedrock-mantle` or `bedrock-runtime`
  * Google Cloud global, multi-region, and regional endpoints: [Claude Models on Google Cloud (Google managed)](https://platform.claude.com/docs/en/build-with-claude/claude-models-on-google-cloud/google-managed#global-multi-region-and-regional-endpoints)
</Note>

## Claude Platform on AWS pricing

[Claude Platform on AWS](https://platform.claude.com/docs/en/build-with-claude/claude-platform-on-aws) bills through AWS Marketplace using Claude Consumption Units (CCUs). Anthropic rates your token usage in USD at standard per-model, per-feature rates, applies any negotiated discount, converts the result to CCUs at $0.01 USD per CCU, and reports the CCU quantity to AWS Marketplace hourly. Your AWS bill shows a single CCU line item.

| Concept | Details |
| ----- | ----- |
| **Billing unit** | Claude Consumption Unit (CCU) |
| **CCU price** | $0.01 USD per CCU (fixed; discounts apply at token-to-CCU conversion, not to the CCU price) |
| **Conversion** | Token usage rated in USD at standard per-model, per-feature rates (same as [Model pricing](https://platform.claude.com/docs/en/about-claude/pricing#model-pricing)), then converted to CCUs at $0.01 USD per CCU |
| **Billing cadence** | Hourly metering to AWS Marketplace; monthly invoices |
| **Payment model** | Arrears only (postpaid); no prepaid credits |
| **Discounts** | Applied as fewer CCUs metered |
| **Tax** | Pre-tax metering; AWS Marketplace handles tax |
| **Cost visibility** | Real-time breakdown in the Claude Console (access through the AWS Console); AWS Cost Explorer shows aggregated CCU |

**CCU:** Claude Consumption Unit. A CCU is a unit of measure used solely for Marketplace Platform invoicing. If Customer accesses the Services through certain Marketplace Platforms (for example, Claude Platform on AWS), usage is invoiced in Claude Consumption Units (“CCU”) rather than per MTok. One hundred (100) CCU represents $1.00 USD of fees owed for the Services, calculated at the applicable prices in the [API section of the Claude pricing page](https://claude.com/pricing#api), after application of any discounts.

### Inference geography

For Claude 4.6 and later models, using `inference_geo: "us"` applies a 1.1x pricing multiplier. `inference_geo: "global"` (default) uses standard pricing. See [Data residency](https://platform.claude.com/docs/en/manage-claude/data-residency) for details.

### Private offers

When you sign up on the AWS Console **Claude Platform on AWS** service page, the AWS Console looks up any private offer associated with your account and prompts you to accept it in AWS Marketplace. Contact your Anthropic account representative for private offer terms.

<Note>
  If you have an existing Amazon Bedrock private offer, contact your Anthropic or AWS account representative before getting started with Claude Platform on AWS to ensure your discounts are applied correctly. Discounts cannot be applied retroactively to usage incurred before your private offer is accepted.
</Note>

## Claude in Microsoft Foundry pricing

[Claude in Microsoft Foundry](https://platform.claude.com/docs/en/build-with-claude/claude-in-microsoft-foundry) bills through the Azure Marketplace using Claude Consumption Units (CCUs). Anthropic rates your token usage in USD at standard per-model, per-feature rates, applies any negotiated discount, converts the result to CCUs at $0.01 USD per CCU, and reports the CCU quantity to the Azure Marketplace hourly. Your Azure bill shows a single CCU line item.

| Concept | Details |
| ----- | ----- |
| **Billing unit** | Claude Consumption Unit (CCU) |
| **CCU price** | $0.01 USD per CCU (fixed; discounts apply at token-to-CCU conversion, not to the CCU price) |
| **Conversion** | Token usage rated in USD at standard per-model, per-feature rates (same as [Model pricing](https://platform.claude.com/docs/en/about-claude/pricing#model-pricing)), then converted to CCUs at $0.01 USD per CCU |
| **Billing cadence** | Hourly metering to the Azure Marketplace; monthly invoices |
| **Payment model** | Arrears only (postpaid); no prepaid credits |
| **Discounts** | Applied as fewer CCUs metered |
| **Tax** | Pre-tax metering; Azure Marketplace handles tax |
| **Cost visibility** | Azure Cost Management shows aggregated CCU |

**CCU:** Claude Consumption Unit. A CCU is a unit of measure used solely for Marketplace Platform invoicing. If Customer accesses the Services through certain Marketplace Platforms (for example, Claude Platform on AWS, Claude in Microsoft Foundry), usage is invoiced in Claude Consumption Units (“CCU”) rather than per MTok. One hundred (100) CCU represents $1.00 USD of fees owed for the Services, calculated at the applicable prices in the [API section of the Claude pricing page](https://claude.com/pricing#api), after application of any discounts.

### Inference geography

Deployments hosted on Azure can use the US Data Zone Standard deployment type, which keeps inference within the United States. This is equivalent to `inference_geo: "us"` on the Claude API and applies the same 1.1x pricing multiplier. See [Data residency](https://platform.claude.com/docs/en/manage-claude/data-residency) for details.

## Feature-specific pricing

### Prompt caching

Prompt caching reduces costs and latency by reusing previously processed portions of your prompt across API calls. Instead of reprocessing the same large system prompt, document, or conversation history on every request, the API reads from cache at a fraction of the standard input price.

You pay for a cache write when content is first stored, and for a cache read (hit) when a later request retrieves it. Each is priced relative to the model’s base input price:

| Cache operation | Multiplier | Duration |
| ----- | ----- | ----- |
| 5-minute cache write | 1.25x base input price | Cache valid for 5 minutes |
| 1-hour cache write | 2x base input price | Cache valid for 1 hour |
| Cache read (hit) | 0.025x to 0.1x base input price | Same duration as the preceding write |

What a cache hit costs depends on the model:

| Model | Cache hit multiplier | Cache hit price per million tokens |
| ----- | ----- | ----- |
| Claude Fable 5.2 and Claude Mythos 5.2 | 0.025x | $0.20 USD |
| Claude Fable 5.1 and Claude Mythos 5.1 | 0.025x | $0.25 USD |
| Claude Opus 5.6 and Claude Opus 5.5 | 0.05x | $0.20 USD |
| Claude Sonnet 5.6 and Claude Sonnet 5.5 | 0.05x | $0.10 USD |
| All other models | 0.1x | See [Model pricing](https://platform.claude.com/docs/en/about-claude/pricing#model-pricing) |

The 5-minute cache saves money after one read, and the 1-hour cache after two. Cache multipliers stack with other pricing modifiers, including the Batch API discount and data residency.

For setup, supported models, and code examples, see [Prompt caching](https://platform.claude.com/docs/en/build-with-claude/prompt-caching).

### Data residency pricing

For Claude 4.6 and later models, specifying US-only inference through the `inference_geo` parameter incurs a 1.1x multiplier on all token pricing categories, including input tokens, output tokens, cache writes, and cache reads. On Claude Haiku 5.5, the multiplier also applies to the higher prices for prompts over 100,000 tokens (see [Long context pricing](https://platform.claude.com/docs/en/about-claude/pricing#long-context-pricing)). Global routing (the default) uses standard pricing.

Whether the 1.1x multiplier applies depends on the platform:

* **Claude API (first-party), Claude Platform on AWS, and Claude Models on Google Cloud (Anthropic managed):** The multiplier applies.
* **Claude in Microsoft Foundry:** The multiplier applies to deployments that use the US Data Zone Standard deployment type (see [Inference geography](https://platform.claude.com/docs/en/about-claude/pricing#foundry-inference-geography)).
* **Claude Models on Google Cloud (Google managed) and Amazon Bedrock:** These partner-operated platforms have independent regional pricing. For their price lists, see the [Cloud platform pricing](https://platform.claude.com/docs/en/about-claude/pricing#cloud-platform-pricing) section.

Models earlier than Claude 4.6 don’t support the `inference_geo` parameter and always use standard pricing. On these models, a request that includes the parameter returns a 400 error.

For more information, see [Data residency](https://platform.claude.com/docs/en/manage-claude/data-residency).

### Fast mode pricing

[Fast mode](https://platform.claude.com/docs/en/build-with-claude/fast-mode) provides up to 2.5x higher output tokens per second at premium pricing. The following prices apply across the full context window, including requests over 200k input tokens:

| Model | Input | Output |
| ----- | ----- | ----- |
| Claude Fable 5.2 | $16 USD / MTok | $80 USD / MTok |
| Claude Mythos 5.2 | $16 USD / MTok | $80 USD / MTok |
| Claude Opus 5.6 | $8 USD / MTok | $40 USD / MTok |
| Claude Opus 5.5 | $8 USD / MTok | $40 USD / MTok |
| Claude Opus 5 | $10 USD / MTok | $50 USD / MTok |

[Availability of fast mode](https://platform.claude.com/docs/en/build-with-claude/fast-mode#feature-availability) lists the platforms for each model. For Claude Opus 5.6, these prices apply on Claude Models on Google Cloud (Anthropic managed). Fast mode is in research preview for Claude Opus 5.

[Prompt caching multipliers](https://platform.claude.com/docs/en/about-claude/pricing#prompt-caching) and the [data residency multiplier](https://platform.claude.com/docs/en/about-claude/pricing#data-residency-pricing) apply on top of fast mode prices. Fast mode is not available with the [Batch API](https://platform.claude.com/docs/en/about-claude/pricing#batch-processing).

On Claude Models on Google Cloud (Google managed), Google Cloud sets fast mode prices, including the price for Claude Opus 5.6. For those prices and for how other cloud platforms bill, see [Cloud platform pricing](https://platform.claude.com/docs/en/about-claude/pricing#cloud-platform-pricing).

### Batch processing

The Batch API allows asynchronous processing of large volumes of requests with a 50 percent discount on both input and output tokens.

| Model | Batch input | Batch output |
| :---- | :---- | :---- |
| Claude Fable 5.2 | $4 / MTok | $20 / MTok |
| Claude Mythos 5.2 ([limited availability](https://support.claude.com/articles/14604842)) | $4 / MTok | $20 / MTok |
| Claude Fable 5.1 | $5 / MTok | $25 / MTok |
| Claude Mythos 5.1 ([limited availability](https://support.claude.com/articles/14604842)) | $5 / MTok | $25 / MTok |
| Claude Fable 5 | $5 / MTok | $25 / MTok |
| Claude Mythos 5 ([limited availability](https://support.claude.com/articles/14604842)) | $5 / MTok | $25 / MTok |
| Claude Opus 5.6 | $2 / MTok | $10 / MTok |
| Claude Opus 5.5 | $2 / MTok | $10 / MTok |
| Claude Opus 5 | $2.50 / MTok | $12.50 / MTok |
| Claude Opus 4.8 | $2.50 / MTok | $12.50 / MTok |
| Claude Opus 4.7 | $2.50 / MTok | $12.50 / MTok |
| Claude Opus 4.6 | $2.50 / MTok | $12.50 / MTok |
| Claude Opus 4.5 | $2.50 / MTok | $12.50 / MTok |
| Claude Opus 4.1 ([retired, except on Claude Models on Google Cloud (Google managed) and Bedrock](https://platform.claude.com/docs/en/about-claude/model-deprecations)) | $7.50 / MTok | $37.50 / MTok |
| Claude Opus 4 ([retired, except on Claude Models on Google Cloud (Google managed)](https://platform.claude.com/docs/en/about-claude/model-deprecations)) | $7.50 / MTok | $37.50 / MTok |
| Claude Sonnet 5.6 | $1 / MTok | $5 / MTok |
| Claude Sonnet 5.5 | $1 / MTok | $5 / MTok |
| Claude Sonnet 5 | $1 / MTok | $5 / MTok |
| Claude Sonnet 4.6 | $1.50 / MTok | $7.50 / MTok |
| Claude Sonnet 4.5 ([retired, except on Amazon Bedrock (bedrock-runtime)](https://platform.claude.com/docs/en/about-claude/model-deprecations)) | $1.50 / MTok | $7.50 / MTok |
| Claude Sonnet 4 ([retired, except on Claude Models on Google Cloud (Google managed)](https://platform.claude.com/docs/en/about-claude/model-deprecations)) | $1.50 / MTok | $7.50 / MTok |
| Claude Haiku 5.5 (for prompts up to 100,000 tokens) | $0.05 / MTok | $0.25 / MTok |
| Claude Haiku 5.5 (for prompts over 100,000 tokens) | $0.25 / MTok | $1.25 / MTok |
| Claude Haiku 4.5 | $0.50 / MTok | $2.50 / MTok |

* **MTok:** Million tokens. $5 / MTok is $5 for every million tokens.
* **Limited access:** Available only to organizations verified through Anthropic’s verification programs, such as the [Cyber Verification Program](https://support.claude.com/articles/14604842). To request access, apply to the program that covers your use case.
* **Retired:** May still be available on other cloud platforms. See [Model deprecations](https://platform.claude.com/docs/en/about-claude/model-deprecations) for more.

For more information about batch processing, see [Batch processing](https://platform.claude.com/docs/en/build-with-claude/batch-processing).

### Long context pricing

Claude 4.6 and later models (except Claude Haiku 5.5) and [Claude Mythos Preview](https://anthropic.com/glasswing) include the full [1M token context window](https://platform.claude.com/docs/en/build-with-claude/context-windows) at standard pricing. (A 900k-token request is billed at the same per-token rate as a 9k-token request.) Prompt caching and batch processing discounts apply at standard rates across the full context window.

Claude Haiku 5.5 is priced by prompt length: a request whose prompt is over 100,000 tokens pays higher prices. A request’s prompt length counts all of its input tokens, including cache reads and cache writes. Each request is priced on its own: a request over the threshold pays the higher prices even when part of its prompt is a cache hit, and earlier requests keep the prices they were billed at. The [model pricing](https://platform.claude.com/docs/en/about-claude/pricing#model-pricing) and [batch processing pricing](https://platform.claude.com/docs/en/about-claude/pricing#batch-processing) sections list both sets of prices.

### Tool use pricing

Tool use requests are priced based on:

1. The total number of input tokens sent to the model (including in the `tools` parameter).
2. The number of output tokens generated.
3. For server-side tools, additional usage-based pricing (for example, web search charges per search performed).

Client-side tools are priced the same as any other Claude API request, although server-side tools can incur additional charges based on their specific usage.

The additional tokens from tool use come from:

* The `tools` parameter in API requests (tool names, descriptions, and schemas)
* `tool_use` content blocks in API requests and responses
* `tool_result` content blocks in API requests

When you use `tools`, the API also automatically includes a special system prompt for the model that enables tool use. The following table lists the number of tool use tokens that each model requires (excluding the additional tokens listed earlier). The table assumes that you provide at least one tool. If you provide no `tools`, a tool choice of `none` uses 0 additional system prompt tokens.

| Model | Tool use system prompt tokens: auto, none | Tool use system prompt tokens: any, tool |
| :---- | :---- | :---- |
| Claude Opus 5.6 | 285 tokens |  |
| Claude Opus 5.5 | 286 tokens |  |
| Claude Opus 5 | 286 tokens | 406 tokens |
| Claude Opus 4.8 | 290 tokens | 410 tokens |
| Claude Opus 4.7 | 675 tokens | 804 tokens |
| Claude Opus 4.6 | 497 tokens | 589 tokens |
| Claude Opus 4.5 | 496 tokens | 588 tokens |
| Claude Opus 4.1 ([retired, except on Claude Models on Google Cloud (Google managed) and Bedrock](https://platform.claude.com/docs/en/about-claude/model-deprecations)) | 313 tokens | 315 tokens |
| Claude Opus 4 ([retired, except on Claude Models on Google Cloud (Google managed)](https://platform.claude.com/docs/en/about-claude/model-deprecations)) | 313 tokens | 315 tokens |
| Claude Sonnet 5.6 | 285 tokens |  |
| Claude Sonnet 5.5 | 286 tokens |  |
| Claude Sonnet 5 | 354 tokens | 474 tokens |
| Claude Sonnet 4.6 | 497 tokens | 589 tokens |
| Claude Sonnet 4.5 ([retired, except on Amazon Bedrock (bedrock-runtime)](https://platform.claude.com/docs/en/about-claude/model-deprecations)) | 496 tokens | 588 tokens |
| Claude Sonnet 4 ([retired, except on Claude Models on Google Cloud (Google managed)](https://platform.claude.com/docs/en/about-claude/model-deprecations)) | 313 tokens | 315 tokens |
| Claude Haiku 5.5 | 286 tokens | 406 tokens |
| Claude Haiku 4.5 | 496 tokens | 588 tokens |

* **auto, none:** The count when tool\_choice is auto or none.
* **any, tool:** The count when tool\_choice is any or tool.
* **Retired:** May still be available on other cloud platforms. See [Model deprecations](https://platform.claude.com/docs/en/about-claude/model-deprecations) for more.

These token counts are added to your normal input and output tokens to calculate the total cost of a request.

To estimate a request’s input tokens, including its tools, see [Token counting](https://platform.claude.com/docs/en/build-with-claude/token-counting). Counting also works for models that the table doesn’t list.

For each model’s token prices, see [Model pricing](https://platform.claude.com/docs/en/about-claude/pricing#model-pricing). For implementation and best practices, see [Tool use with Claude](https://platform.claude.com/docs/en/agents-and-tools/tool-use/overview).

### Specific tool pricing

#### Bash tool

The bash tool definition adds the following input tokens to your request. This is in addition to the per-model [tool use system prompt](https://platform.claude.com/docs/en/agents-and-tools/tool-use/overview#pricing) that applies whenever any tool is present.

| Model | Additional input tokens |
| ----- | ----- |
| Claude 4.7 and later models and Claude Mythos Preview | 325 tokens |
| Claude 4.6 and earlier models | 244 tokens |

Additional tokens are consumed by:

* Command outputs (stdout/stderr)
* Error messages
* Large file contents

See [tool use pricing](https://platform.claude.com/docs/en/about-claude/pricing#tool-use-pricing) for complete pricing details.

#### Code execution tool

**Code execution is free when used with web search or web fetch.** When `web_search_20260209` (or later) or `web_fetch_20260209` (or later) is included in your API request, there are no additional charges for code execution tool calls beyond the standard input and output token costs.

When used without these tools, code execution is billed by execution time, tracked separately from token usage:

* Execution time has a minimum of 5 minutes.
* Each organization receives **1,550 free hours** of usage per month.
* Additional usage beyond 1,550 hours is billed at **$0.05 USD per hour, per container**.
* If files are included in the request, execution time is billed even if the tool is not called, because files are preloaded onto the container.

Code execution usage is tracked in the response:

```json
{
  "usage": {
    "input_tokens": 105,
    "output_tokens": 239,
    "server_tool_use": {
      "code_execution_requests": 1
    }
  }
}
```

#### Text editor tool

The text editor tool uses the same pricing structure as other tools used with Claude. It follows the standard input and output token pricing based on the Claude model you’re using.

In addition to the base tokens, the following additional input tokens are needed for the text editor tool:

| Tool | Additional input tokens |
| ----- | ----- |
| `text_editor_20250728` (Claude 4.7 and later models and Claude Mythos Preview) | 974 tokens |
| `text_editor_20250728` (Claude 4.6 and earlier models) | 745 tokens |

See [tool use pricing](https://platform.claude.com/docs/en/about-claude/pricing#tool-use-pricing) for complete pricing details.

#### Web search tool

Web search usage is charged in addition to token usage:

```json
{
  "usage": {
    "input_tokens": 105,
    "output_tokens": 6039,
    "cache_read_input_tokens": 7123,
    "cache_creation_input_tokens": 7345,
    "server_tool_use": {
      "web_search_requests": 1
    }
  }
}
```

On the Claude API, web search costs **$10 USD per 1,000 searches**, plus standard token costs for search-generated content. Search results count as input tokens, both while Claude keeps searching within a turn and in later conversation turns.

Each web search counts as one use, regardless of the number of results returned. A web search that fails with an error is not billed.

#### Web fetch tool

Web fetch usage has **no additional charges** beyond standard token costs:

```json
{
  "usage": {
    "input_tokens": 25039,
    "output_tokens": 931,
    "cache_read_input_tokens": 0,
    "cache_creation_input_tokens": 0,
    "server_tool_use": {
      "web_fetch_requests": 1
    }
  }
}
```

The web fetch tool is available on the Claude API at **no additional cost**. You only pay standard token costs for the fetched content that becomes part of your conversation context.

To protect against inadvertently fetching large content that would consume excessive tokens, use the `max_content_tokens` parameter to set appropriate limits based on your use case and budget considerations.

Example token usage for typical content:

* Average webpage (10 kB): \~2,500 tokens
* Large documentation page (100 kB): \~25,000 tokens
* Research paper PDF (500 kB): \~125,000 tokens

#### Computer use tool

Computer use follows the standard [tool use pricing in the tool use overview](https://platform.claude.com/docs/en/agents-and-tools/tool-use/overview#pricing). When using the computer use tool:

**Toolset definition overhead:** Declaring `computer_toolset_20260801` with its default members adds about 4,500 input tokens to a request: about 4,590 on Claude Sonnet 5 and about 4,520 on the other supported models. These tokens cover the member tool definitions and the tool use system prompt. Disabling `zoom` with `configs` removes about 410 of those tokens. The response `usage` reports the exact count for a request, and you can estimate it in advance with the [token counting endpoint](https://platform.claude.com/docs/en/build-with-claude/token-counting).

**Earlier tool versions:** The following figures apply to the `computer_20251124` and `computer_20250124` tool versions, not to `computer_toolset_20260801`:

* System prompt overhead: 466–499 tokens added to the system prompt
* Tool definition: about 735 input tokens for each tool definition (measured with `computer_20250124`)

**Additional token consumption:**

* Screenshot and zoom images returned in tool results, billed as image input (see [Resolution and token cost](https://platform.claude.com/docs/en/build-with-claude/vision#evaluate-image-size))
* Tool execution results returned to Claude

<Note>
  If you’re also using bash or text editor tools alongside computer use, those tools have their own token costs as documented in their respective pages.
</Note>

#### Browser use tool

Browser use follows the standard [tool use pricing in the tool use overview](https://platform.claude.com/docs/en/agents-and-tools/tool-use/overview#pricing). When using the browser use tool:

**Toolset definition overhead:** Declaring `browser_toolset_20260801` with its default members adds about 6,600 input tokens to a request: about 6,670 on Claude Sonnet 5 and about 6,610 on the other supported models. These tokens cover the member tool definitions and the tool use system prompt. Enabling all four optional members adds about 880 tokens, and disabling members with `configs` reduces the count. The response `usage` reports the exact count for a request, and you can estimate it in advance with the [token counting endpoint](https://platform.claude.com/docs/en/build-with-claude/token-counting).

**Additional token consumption:**

* Screenshot and zoom images returned in tool results, billed as image input (see [Resolution and token cost](https://platform.claude.com/docs/en/build-with-claude/vision#evaluate-image-size))
* Text tool results returned to Claude, such as accessibility trees, page text, and console or network entries

<Note>
  If you also use the computer use tool, bash tool, text editor tool, or your own tools alongside browser use, those tools have their own token costs as documented on their respective pages.
</Note>

## Claude Managed Agents pricing

[Claude Managed Agents](https://platform.claude.com/docs/en/managed-agents/overview) is billed on two dimensions: tokens and session runtime.

On Claude Platform on AWS, session token and runtime charges convert to Claude Consumption Units at the standard rate (see [Claude Platform on AWS pricing](https://platform.claude.com/docs/en/about-claude/pricing#claude-platform-on-aws-pricing)). [Claude Models on Google Cloud (Anthropic managed)](https://platform.claude.com/docs/en/build-with-claude/claude-models-on-google-cloud/anthropic-managed#billing) also bills usage in Claude Consumption Units.

For pricing of [self-hosted Claude Managed Agents](https://platform.claude.com/docs/en/managed-agents/self-hosted), contact your Anthropic account team.

On Amazon Bedrock, AWS bills Claude Managed Agents usage, and the rates in this section don’t apply. See [Cloud platform pricing](https://platform.claude.com/docs/en/about-claude/pricing#cloud-platform-pricing).

### Tokens

All tokens consumed by a Claude Managed Agents session are billed at the rates shown in [Model pricing](https://platform.claude.com/docs/en/about-claude/pricing#model-pricing). These pricing rules also apply:

* [Prompt caching multipliers](https://platform.claude.com/docs/en/about-claude/pricing#prompt-caching) apply identically.
* Web search triggered inside a session incurs the standard $10 USD per 1,000 searches.
* [Fast mode premium pricing](https://platform.claude.com/docs/en/about-claude/pricing#fast-mode-pricing) applies when an agent’s `model.speed` is set to `"fast"`.

The [data residency multiplier](https://platform.claude.com/docs/en/about-claude/pricing#data-residency-pricing) also applies: when an agent’s `model.inference_geo` is pinned to `"us"`, tokens consumed by sessions running that agent are billed at 1.1x the standard rates, the same multiplier that applies to US-only inference on the Messages API.

The following Messages API modifiers do **not** apply to Claude Managed Agents sessions:

| Modifier | Why it doesn’t apply |
| ----- | ----- |
| [Batch API discount](https://platform.claude.com/docs/en/about-claude/pricing#batch-processing) | Sessions are stateful and interactive. There is no batch mode. |
| [Cloud platform pricing](https://platform.claude.com/docs/en/about-claude/pricing#cloud-platform-pricing) | Not available on partner-operated cloud platforms, except Amazon Bedrock. There, AWS bills sessions, and the Claude Managed Agents rates on this page don’t apply. |

### Session runtime

| SKU | Rate | Metering |
| ----- | ----- | ----- |
| Session runtime | $0.08 USD per session-hour | `running` status duration |

Runtime is measured to the millisecond and accrues only while the session’s status is `running`. Time spent `idle` (waiting for your next message or a tool confirmation), `rescheduling`, or `terminated` does not count toward runtime. A session with async tools stays `running` while other work continues, even when a tool call waits for your answer. See the [cost and budgets of async tools](https://platform.claude.com/docs/en/managed-agents/async-tools-run#cost-and-budgets).

<Note>
  Session runtime replaces the [code execution](https://platform.claude.com/docs/en/about-claude/pricing#code-execution-tool) container-hour billing model when using Claude Managed Agents. You are not separately billed for container hours on top of session runtime.
</Note>

### Worked example

In this example, a 1-hour coding session using Claude Opus 5.6 consumes 50,000 input tokens and 15,000 output tokens:

| Line item | Calculation | Cost |
| ----- | ----- | ----- |
| Input tokens | 50,000 × $4 USD / 1,000,000 | $0.20 USD |
| Output tokens | 15,000 × $20 USD / 1,000,000 | $0.30 USD |
| Session runtime | 1.0 hour × $0.08 USD | $0.08 USD |
| **Total** |  | **$0.58 USD** |

If prompt caching is active and 40,000 of the input tokens are cache reads:

| Line item | Calculation | Cost |
| ----- | ----- | ----- |
| Uncached input tokens | 10,000 × $4 USD / 1,000,000 | $0.04 USD |
| Cache read tokens | 40,000 × $4 USD × 0.05 / 1,000,000 | $0.008 USD |
| Output tokens | 15,000 × $20 USD / 1,000,000 | $0.30 USD |
| Session runtime | 1.0 hour × $0.08 USD | $0.08 USD |
| **Total** |  | **$0.428 USD** |

## Additional pricing considerations

### Cost optimization strategies

When building agents with Claude:

1. **Use appropriate models:** Start with Claude Opus 5.6 for most workloads. Then, try a lower [effort](https://platform.claude.com/docs/en/build-with-claude/effort) level or a lower-cost model (Claude Sonnet 5.6 or Claude Haiku 5.5). Compare the cost per completed task, as [Optimizing for cost and intelligence](https://platform.claude.com/docs/en/about-claude/models/optimizing-for-cost-and-intelligence) describes.
2. **Implement prompt caching:** Reduce costs for repeated context.
3. **Batch operations:** Use the Batch API for non-time-sensitive tasks.
4. **Monitor usage patterns:** Track token consumption to identify optimization opportunities.

<Tip>
  For high-volume agent applications, contact the [enterprise sales team](https://claude.com/contact-sales) for custom pricing arrangements.
</Tip>

### Rate limits

Rate limits vary by usage tier and affect how many requests you can make:

* **Start tier:** Entry-level limits for getting started
* **Build tier:** Increased limits for growing applications
* **Scale tier:** Highest standard limits for production workloads

For detailed rate limit information, see [Rate limits](https://platform.claude.com/docs/en/api/rate-limits).

For limits beyond the Scale tier or custom pricing arrangements, [contact the sales team](https://claude.com/contact-sales).

### Volume discounts

Volume discounts might be available for high-volume users. These are negotiated on a case-by-case basis.

* Standard usage tiers use the pricing shown in [Model pricing](https://platform.claude.com/docs/en/about-claude/pricing#model-pricing).
* Enterprise customers can [email sales](mailto:sales@anthropic.com) for custom pricing.
* Academic and research discounts might be available.

### Enterprise pricing

For enterprise customers with specific needs:

* Custom rate limits
* Volume discounts
* Dedicated support
* Custom terms

To discuss enterprise pricing options, email [sales@anthropic.com](mailto:sales@anthropic.com) or [contact sales from the Claude Console](https://platform.claude.com/spending/rate-limits).

## Billing and payment

* Billing is based on actual monthly usage.
* All payments are in USD.
* Credit card and invoicing options are available.
* Usage tracking is available in the [Claude Console](https://platform.claude.com/).

## Frequently asked questions

### How is token usage calculated?

Tokens are pieces of text that models process. How many tokens the same text produces depends on the model’s tokenizer, the language, and the type of content. Claude 4.7 and later models and Claude Mythos Preview (`claude-mythos-preview`) use a newer tokenizer that produces approximately 30 percent more tokens for the same text than earlier models. To see how many tokens a request uses on a specific model, count it with [Token counting](https://platform.claude.com/docs/en/build-with-claude/token-counting) and that model’s ID.

### Are there free tiers or trials?

The Claude API has no free tier or self-serve trial, and new accounts don’t include free credits. To get started, do one of the following:

* Buy credits on the [Billing](https://platform.claude.com/spending/billing) page (`platform.claude.com/spending/billing`) in the Claude Console. The minimum purchase is $5 USD.
* If you have a Claude Max, Ultra, or Team plan, claim the monthly API credits it includes. See [API credits for Max, Ultra, and Team plans](https://platform.claude.com/docs/en/about-claude/api-credits-for-subscribers).
* If you’re evaluating the Claude API for enterprise use, [contact sales](https://claude.com/contact-sales) about a trial.

### How do discounts stack?

Batch API and prompt caching discounts can be combined. For example, using both features together provides significant cost savings compared to standard API calls. See [prompt caching pricing](https://platform.claude.com/docs/en/about-claude/pricing#prompt-caching) for how the multipliers interact.

### What payment methods are accepted?

Major credit cards are accepted for standard accounts. To buy credits or manage your payment methods, go to the [Billing](https://platform.claude.com/spending/billing) page (`platform.claude.com/spending/billing`) in the Claude Console. Enterprise customers can arrange invoicing and other payment methods.

For additional questions about pricing, contact [support@anthropic.com](mailto:support@anthropic.com).
